---
name: vendor-check
description: Check the status of existing agreements with a vendor across all connected systems — CLM, CRM, email, and document storage — with gap analysis and upcoming deadlines. Use when onboarding or renewing a vendor, when you need a consolidated view of what's signed and what's missing (MSA, DPA, SOW), or when checking for approaching expirations and surviving obligations.
argument-hint: "[vendor name]"
---

# /vendor-check -- Vendor Agreement Status

> If you see unfamiliar placeholders or need to check which tools are connected, see [CONNECTORS.md](../../CONNECTORS.md).

Check the status of existing agreements with a vendor across all connected systems. Provides a consolidated view of the legal relationship.

**Important**: This command assists with legal workflows but does not provide legal advice. Agreement status reports should be verified against original documents by qualified legal professionals.

## Invocation

```
/vendor-check [vendor name]
```

If no vendor name is provided, prompt the user to specify which vendor to check.

## Workflow

### Step 1: Identify the Vendor

Accept the vendor name from the user. Handle common variations:
- Full legal name vs. trade name (e.g., "Alphabet Inc." vs. "Google")
- Abbreviations (e.g., "AWS" vs. "Amazon Web Services")
- Parent/subsidiary relationships

Ask the user to clarify if the vendor name is ambiguous.

### Step 2: Search Connected Systems

Search for the vendor across all available connected systems, in priority order:

#### CLM (Contract Lifecycle Management) -- If Connected
Search for all contracts involving the vendor:
- Active agreements
- Expired agreements (last 3 years)
- Agreements in negotiation or pending signature
- Amendments and addenda

#### CRM -- If Connected
Search for the vendor/account record:
- Account status and relationship type
- Associated opportunities or deals
- Contact information for vendor's legal/contracts team

#### Email -- If Connected
Search for recent relevant correspondence:
- Contract-related emails (last 6 months)
- NDA or agreement attachments
- Negotiation threads

#### Documents (e.g., Box, Egnyte, SharePoint) -- If Connected
Search for:
- Executed agreements
- Redlines and drafts
- Due diligence materials

#### Chat (e.g., Slack, Teams) -- If Connected
Search for recent mentions:
- Contract requests involving this vendor
- Legal questions about the vendor
- Relevant team discussions (last 3 months)

### Step 3: Compile Agreement Status

For each agreement found, report:

| Field | Details |
|-------|---------|
| **Agreement Type** | NDA, MSA, SOW, DPA, SLA, License Agreement, etc. |
| **Status** | Active, Expired, In Negotiation, Pending Signature |
| **Effective Date** | When the agreement started |
| **Expiration Date** | When it expires or renews |
| **Auto-Renewal** | Yes/No, with renewal term and notice period |
| **Key Terms** | Liability cap, governing law, termination provisions |
| **Amendments** | Any amendments or addenda on file |

### Step 4: Gap Analysis

Identify what agreements exist and what might be missing:

```
## Agreement Coverage

[CHECK] NDA -- [status]
[CHECK/MISSING] MSA -- [status or "Not found"]
[CHECK/MISSING] DPA -- [status or "Not found"]
[CHECK/MISSING] SOW(s) -- [status or "Not found"]
[CHECK/MISSING] SLA -- [status or "Not found"]
[CHECK/MISSING] Insurance Certificate -- [status or "Not found"]
```

Flag any gaps that may be needed based on the relationship type (e.g., if there is an MSA but no DPA and the vendor handles personal data).

### Step 5: Generate Report

Output a consolidated report:

```
## Vendor Agreement Status: [Vendor Name]

**Search Date**: [today's date]
**Sources Checked**: [list of systems searched]
**Sources Unavailable**: [list of systems not connected, if any]

## Relationship Overview

**Vendor**: [full legal name]
**Relationship Type**: [vendor/partner/customer/etc.]
**CRM Status**: [if available]

## Agreement Summary

### [Agreement Type 1] -- [Status]
- **Effective**: [date]
- **Expires**: [date] ([auto-renews / does not auto-renew])
- **Key Terms**: [summary of material terms]
- **Location**: [where the executed copy is stored]

### [Agreement Type 2] -- [Status]
[etc.]

## Gap Analysis

[What's in place vs. what may be needed]

## Upcoming Actions

- [Any approaching expirations or renewal deadlines]
- [Required agreements not yet in place]
- [Amendments or updates that may be needed]

## Notes

[Any relevant context from email/chat searches]
```

### Step 6: Handle Missing Sources

If key systems are not connected via MCP:

- **No CLM**: Note that no CLM is connected. Suggest the user check their CLM manually. Report what was found in other systems.
- **No CRM**: Skip CRM context. Note the gap.
- **No Email**: Note that email was not searched. Suggest the user search their email for "[vendor name] agreement" or "[vendor name] NDA".
- **No Documents**: Note that document storage was not searched.

Always clearly state which sources were checked and which were not, so the user knows the completeness of the report.

## Notes

- If no agreements are found in any connected system, report that clearly and ask the user if they have agreements stored elsewhere
- For vendor groups (e.g., a vendor with multiple subsidiaries), ask whether the user wants to check a specific entity or the entire group
- Flag any agreements that are expired but may still have surviving obligations (confidentiality, indemnification, etc.)
- If an agreement is approaching expiration (within 90 days), highlight this prominently
